---
description: List all configured hookify rules
allowed-tools: ["Glob", "Read", "Skill"]
---

# List Hookify Rules

**Load hookify:writing-rules skill first** to understand rule format.

Show all configured hookify rules in the project.

## Steps

1. Use Glob tool to find all hookify rule files:
   ```
   pattern: ".claude/hookify.*.local.md"
   ```

2. For each file found:
   - Use Read tool to read the file
   - Extract frontmatter fields: name, enabled, event, pattern
   - Extract message preview (first 100 chars)

3. Present results in a table:

```
## Configured Hookify Rules

| Name | Enabled | Event | Pattern | File |
|------|---------|-------|---------|------|
| warn-dangerous-rm | ✅ Yes | bash | rm\s+-rf | hookify.dangerous-rm.local.md |
| warn-console-log | ✅ Yes | file | console\.log\( | hookify.console-log.local.md |
| check-tests | ❌ No | stop | .* | hookify.require-tests.local.md |

**Total**: 3 rules (2 enabled, 1 disabled)
```

4. For each rule, show a brief preview:
```
### warn-dangerous-rm
**Event**: bash
**Pattern**: `rm\s+-rf`
**Message**: "⚠️ **Dangerous rm command detected!** This command could delete..."

**Status**: ✅ Active
**File**: .claude/hookify.dangerous-rm.local.md
```

5. Add helpful footer:
```
---

To modify a rule: Edit the .local.md file directly
To disable a rule: Set `enabled: false` in frontmatter
To enable a rule: Set `enabled: true` in frontmatter
To delete a rule: Remove the .local.md file
To create a rule: Use `/hookify` command

**Remember**: Changes take effect immediately - no restart needed
```

## If No Rules Found

If no hookify rules exist:

```
## No Hookify Rules Configured

You haven't created any hookify rules yet.

To get started:
1. Use `/hookify` to analyze conversation and create rules
2. Or manually create `.claude/hookify.my-rule.local.md` files
3. See `/hookify:help` for documentation

Example:
```
/hookify Warn me when I use console.log
```

Check `${CLAUDE_PLUGIN_ROOT}/examples/` for example rule files.
```
