---
name: block-dangerous-rm
enabled: true
event: bash
pattern: rm\s+-rf
action: block
---

⚠️ **Dangerous rm command detected!**

This command could delete important files. Please:
- Verify the path is correct
- Consider using a safer approach
- Make sure you have backups
