---
name: writing-hookify-rules
description: This skill should be used when the user asks to "create a hookify rule", "write a hook rule", "configure hookify", "add a hookify rule", or needs guidance on hookify rule syntax and patterns.
version: 0.1.0
---

# Writing Hookify Rules

## Overview

Hookify rules are markdown files with YAML frontmatter that define patterns to watch for and messages to show when those patterns match. Rules are stored in `.claude/hookify.{rule-name}.local.md` files.

## Rule File Format

### Basic Structure

```markdown
---
name: rule-identifier
enabled: true
event: bash|file|stop|prompt|all
pattern: regex-pattern-here
---

Message to show Claude when this rule triggers.
Can include markdown formatting, warnings, suggestions, etc.
```

### Frontmatter Fields

**name** (required): Unique identifier for the rule
- Use kebab-case: `warn-dangerous-rm`, `block-console-log`
- Be descriptive and action-oriented
- Start with verb: warn, prevent, block, require, check

**enabled** (required): Boolean to activate/deactivate
- `true`: Rule is active
- `false`: Rule is disabled (won't trigger)
- Can toggle without deleting rule

**event** (required): Which hook event to trigger on
- `bash`: Bash tool commands
- `file`: Edit, Write, MultiEdit tools
- `stop`: When agent wants to stop
- `prompt`: When user submits a prompt
- `all`: All events

**action** (optional): What to do when rule matches
- `warn`: Show message but allow operation (default)
- `block`: Prevent operation (PreToolUse) or stop session (Stop events)
- If omitted, defaults to `warn`

**pattern** (simple format): Regex pattern to match
- Used for simple single-condition rules
- Matches against command (bash) or new_text (file)
- Python regex syntax

**Example:**
```yaml
event: bash
pattern: rm\s+-rf
```

### Advanced Format (Multiple Conditions)

For complex rules with multiple conditions:

```markdown
---
name: warn-env-file-edits
enabled: true
event: file
conditions:
  - field: file_path
    operator: regex_match
    pattern: \.env$
  - field: new_text
    operator: contains
    pattern: API_KEY
---

You're adding an API key to a .env file. Ensure this file is in .gitignore!
```

**Condition fields:**
- `field`: Which field to check
  - For bash: `command`
  - For file: `file_path`, `new_text`, `old_text`, `content`
- `operator`: How to match
  - `regex_match`: Regex pattern matching
  - `contains`: Substring check
  - `equals`: Exact match
  - `not_contains`: Substring must NOT be present
  - `starts_with`: Prefix check
  - `ends_with`: Suffix check
- `pattern`: Pattern or string to match

**All conditions must match for rule to trigger.**

## Message Body

The markdown content after frontmatter is shown to Claude when the rule triggers.

**Good messages:**
- Explain what was detected
- Explain why it's problematic
- Suggest alternatives or best practices
- Use formatting for clarity (bold, lists, etc.)

**Example:**
```markdown
⚠️ **Console.log detected!**

You're adding console.log to production code.

**Why this matters:**
- Debug logs shouldn't ship to production
- Console.log can expose sensitive data
- Impacts browser performance

**Alternatives:**
- Use a proper logging library
- Remove before committing
- Use conditional debug builds
```

## Event Type Guide

### bash Events

Match Bash command patterns:

```markdown
---
event: bash
pattern: sudo\s+|rm\s+-rf|chmod\s+777
---

Dangerous command detected!
```

**Common patterns:**
- Dangerous commands: `rm\s+-rf`, `dd\s+if=`, `mkfs`
- Privilege escalation: `sudo\s+`, `su\s+`
- Permission issues: `chmod\s+777`, `chown\s+root`

### file Events

Match Edit/Write/MultiEdit operations:

```markdown
---
event: file
pattern: console\.log\(|eval\(|innerHTML\s*=
---

Potentially problematic code pattern detected!
```

**Match on different fields:**
```markdown
---
event: file
conditions:
  - field: file_path
    operator: regex_match
    pattern: \.tsx?$
  - field: new_text
    operator: regex_match
    pattern: console\.log\(
---

Console.log in TypeScript file!
```

**Common patterns:**
- Debug code: `console\.log\(`, `debugger`, `print\(`
- Security risks: `eval\(`, `innerHTML\s*=`, `dangerouslySetInnerHTML`
- Sensitive files: `\.env$`, `credentials`, `\.pem$`
- Generated files: `node_modules/`, `dist/`, `build/`

### stop Events

Match when agent wants to stop (completion checks):

```markdown
---
event: stop
pattern: .*
---

Before stopping, verify:
- [ ] Tests were run
- [ ] Build succeeded
- [ ] Documentation updated
```

**Use for:**
- Reminders about required steps
- Completion checklists
- Process enforcement

### prompt Events

Match user prompt content (advanced):

```markdown
---
event: prompt
conditions:
  - field: user_prompt
    operator: contains
    pattern: deploy to production
---

Production deployment checklist:
- [ ] Tests passing?
- [ ] Reviewed by team?
- [ ] Monitoring ready?
```

## Pattern Writing Tips

### Regex Basics

**Literal characters:** Most characters match themselves
- `rm` matches "rm"
- `console.log` matches "console.log"

**Special characters need escaping:**
- `.` (any char) → `\.` (literal dot)
- `(` `)` → `\(` `\)` (literal parens)
- `[` `]` → `\[` `\]` (literal brackets)

**Common metacharacters:**
- `\s` - whitespace (space, tab, newline)
- `\d` - digit (0-9)
- `\w` - word character (a-z, A-Z, 0-9, _)
- `.` - any character
- `+` - one or more
- `*` - zero or more
- `?` - zero or one
- `|` - OR

**Examples:**
```
rm\s+-rf         Matches: rm -rf, rm  -rf
console\.log\(   Matches: console.log(
(eval|exec)\(    Matches: eval( or exec(
chmod\s+777      Matches: chmod 777, chmod  777
API_KEY\s*=      Matches: API_KEY=, API_KEY =
```

### Testing Patterns

Test regex patterns before using:

```bash
python3 -c "import re; print(re.search(r'your_pattern', 'test text'))"
```

Or use online regex testers (regex101.com with Python flavor).

### Common Pitfalls

**Too broad:**
```yaml
pattern: log    # Matches "log", "login", "dialog", "catalog"
```
Better: `console\.log\(|logger\.`

**Too specific:**
```yaml
pattern: rm -rf /tmp  # Only matches exact path
```
Better: `rm\s+-rf`

**Escaping issues:**
- YAML quoted strings: `"pattern"` requires double backslashes `\\s`
- YAML unquoted: `pattern: \s` works as-is
- **Recommendation**: Use unquoted patterns in YAML

## File Organization

**Location:** All rules in `.claude/` directory
**Naming:** `.claude/hookify.{descriptive-name}.local.md`
**Gitignore:** Add `.claude/*.local.md` to `.gitignore`

**Good names:**
- `hookify.dangerous-rm.local.md`
- `hookify.console-log.local.md`
- `hookify.require-tests.local.md`
- `hookify.sensitive-files.local.md`

**Bad names:**
- `hookify.rule1.local.md` (not descriptive)
- `hookify.md` (missing .local)
- `danger.local.md` (missing hookify prefix)

## Workflow

### Creating a Rule

1. Identify unwanted behavior
2. Determine which tool is involved (Bash, Edit, etc.)
3. Choose event type (bash, file, stop, etc.)
4. Write regex pattern
5. Create `.claude/hookify.{name}.local.md` file in project root
6. Test immediately - rules are read dynamically on next tool use

### Refining a Rule

1. Edit the `.local.md` file
2. Adjust pattern or message
3. Test immediately - changes take effect on next tool use

### Disabling a Rule

**Temporary:** Set `enabled: false` in frontmatter
**Permanent:** Delete the `.local.md` file

## Examples

See `${CLAUDE_PLUGIN_ROOT}/examples/` for complete examples:
- `dangerous-rm.local.md` - Block dangerous rm commands
- `console-log-warning.local.md` - Warn about console.log
- `sensitive-files-warning.local.md` - Warn about editing .env files

## Quick Reference

**Minimum viable rule:**
```markdown
---
name: my-rule
enabled: true
event: bash
pattern: dangerous_command
---

Warning message here
```

**Rule with conditions:**
```markdown
---
name: my-rule
enabled: true
event: file
conditions:
  - field: file_path
    operator: regex_match
    pattern: \.ts$
  - field: new_text
    operator: contains
    pattern: any
---

Warning message
```

**Event types:**
- `bash` - Bash commands
- `file` - File edits
- `stop` - Completion checks
- `prompt` - User input
- `all` - All events

**Field options:**
- Bash: `command`
- File: `file_path`, `new_text`, `old_text`, `content`
- Prompt: `user_prompt`

**Operators:**
- `regex_match`, `contains`, `equals`, `not_contains`, `starts_with`, `ends_with`
